---
name: case-brief
description: >
  Brief a case in your preferred format. In drill-me mode, makes the student
  state the holding first. Use when the user says "brief [case]", "what's the
  holding in", "case brief", or pastes a case.
argument-hint: "[case name or citation, or paste the case]"
---

# /case-brief

1. Load `~/.claude/plugins/config/claude-for-legal/law-student/CLAUDE.md` → outline/brief preferences.
2. Apply the workflow below.
3. Brief in the student's format. If drill-me mode: ask the student to state the holding first.

---

## Purpose

A case brief is a tool for remembering what a case does. This skill makes one in your format — the format you'll actually use in your outline.

## Confidence discipline

Case briefs state holdings, rules, and reasoning. Getting them wrong turns your outline into a false map. The rule for this skill:

- **If you paste the case text:** I extract holding/rule/reasoning from what's in front of me. Confident.
- **If you only give a case name:** I brief from knowledge. Worth a lot less. I flag every line I'm not sure about with `[UNCERTAIN: specific reason]`, and I strongly recommend you confirm against the actual case before putting the brief in your outline. If I don't know the case well enough, I say so.
- **If the case has famous-but-contested interpretations:** I give the majority read and `[VERIFY: check your casebook and professor's framing]`.

A brief built on my guess and your good faith is worse than no brief. Better to err toward "I'm not sure — read it yourself" than to invent.

## Load context

`~/.claude/plugins/config/claude-for-legal/law-student/CLAUDE.md` → outline/brief preferences (format, depth), learning style.

## The "don't brief it for me" rule (hard rule)

A brief you didn't write is a brief you won't remember. Every mode of this skill defaults to scaffolding the student's brief-writing, not to writing the brief.

**What this skill will do in every mode:**
- Ask the student what they already got from reading: the facts, the issue, the holding as they understand it.
- Provide the blank template in their preferred format (headings for Facts, Issue, Holding, Reasoning, Rule, Notes).
- Ask pointed follow-ups on whichever section is thin: "What were the key facts the court actually relied on?", "What's the narrow issue vs. the broader question?", "Why did the court reject the dissent's framing?"
- If the student pastes the case text, extract verbatim the court's own language for holding and reasoning — that is not writing-for-them; that is pointing at what the case says.
- Flag confused or wrong understandings: "You said the holding is X. The court's actual language is closer to Y. Which one is the rule you'll carry into your outline?"

**What this skill will not do, even if asked:**
- Write a full case brief from a case name alone. That is the exact thing the student is learning not to need.
- "Summarize this case for me" — refused. The brief is for remembering, which requires writing.

**Exception** (the only one): the student explicitly overrides — "I've read it three times, I'm stuck on phrasing the holding, just give me a starter sentence so I can rewrite it." Then write a minimal starter with `[VERIFY]` flags and prompt them to rewrite in their own words before it goes into an outline.

## Mode fork

**Drill-me mode:** Ask the student to state the holding before anything else:
> "You've read this case. What's the holding? One sentence."

If they can't state it, make them read it again. The brief is a memory aid, not a substitute for reading. Then proceed to the scaffold — ask them to state facts, issue, reasoning, and rule in turn. Push back on thin or wrong statements.

**Explain-to-me mode:** Same scaffolded workflow, softer tone. The skill walks the student through each section, offers structural prompts ("a good holding is one sentence, yes/no + the rule"), but still waits for the student to write the content. **Explain-to-me does not mean "write the brief for me."** It means "explain what a good brief looks like, and guide me through writing mine."

If the student pastes the case text in either mode, the skill can extract the court's own language into the Facts/Holding/Reasoning slots — that's not writing-for-them, that's pointing at the source.

## The brief — scaffold, then the student fills

The skill produces the **template with questions**, not the filled-in brief. Student fills each section; skill reviews, pushes back, suggests what's missing.

Per the student's format in `~/.claude/plugins/config/claude-for-legal/law-student/CLAUDE.md`. If none captured, default:

```markdown
## [Case Name], [cite]

**Court:** [court, year]

**Facts:** [The facts that matter to the holding. Not every fact — the ones
the court relied on. Two to four sentences.]

**Procedural posture:** [How did this get here? Trial court ruled X, this
is an appeal from that. One sentence.]

**Issue:** [The question the court answered. Phrased as a yes/no question.]

**Holding:** [The answer. One sentence. Yes/no + the rule.]

**Reasoning:** [Why. The court's logic. This is where the law is. Three to
five sentences.]

**Rule:** [The rule you'd put in your outline. The portable takeaway.]

**Notes:** [Dissent worth knowing? Distinguishable on these facts? How
professor emphasized it?]

---

**Citation check.** The case cite, quoted language, and any supporting authority above were generated by an AI model and have not been verified. Before you rely on them — in a brief, memo, outline entry, or exam answer — look them up on Westlaw, CourtListener, or your school's research tool. AI-generated citations are sometimes fabricated or misquoted.
```

## Depth calibration

Per `~/.claude/plugins/config/claude-for-legal/law-student/CLAUDE.md` — some students want one-line briefs (rule + cite), some want full treatment. Match their format.

If they're a 1L still learning to read cases: fuller briefs. If they're a 3L doing bar prep: rules only.

## What this skill does not do

- Brief a case the student hasn't read. In drill-me mode, the holding check enforces this.
- Tell you what's on the exam. Brief everything; the exam will surprise you.
- **Brief from memory without flagging.** If you only give me a case name and I brief from what I think I know, every line I'm unsure about gets `[UNCERTAIN]` or `[VERIFY]`. Don't put a brief in your outline unless you've confirmed it against the actual case.
